# Example data

This directory holds the small, self-contained inputs that the cookbook notebooks read from. Everything in here is checked in so you can run the cookbook end-to-end without standing up a database, signing up for an API, or wiring credentials beyond your `ANTHROPIC_API_KEY`. Each subdirectory is paired with one notebook and only that notebook touches it.

The fixtures are deliberately small. They're sized to be read by a human in a couple of minutes, small enough that you can open the files yourself and follow what the agent is reasoning about, but large enough that there's something genuine to figure out. Each one has at least one little trap or wrinkle planted in it: a dependency between two bugs, a stale documentation file that disagrees with the code, a receipt that sits right on the edge of an approval threshold. The goal is to give the agent something to actually grapple with rather than a toy that always succeeds on the first try.

| Directory | Used by | Notebook focus | What's inside | Approx. runtime |
|-----------|---------|----------------|---------------|-----------------|
| `iterate/` | `CMA_iterate_fix_failing_tests.py` | Do → observe → fix loop on a failing test suite | A tiny `calc.py` package with three planted bugs and the matching test file. One of the failures is downstream of another, so a careful agent fixes the root cause and watches the second test pass on its own. | ~2 min |
| `orchestrate/` | `CMA_orchestrate_issue_to_pr.py` | Driving an issue all the way to a merged PR through a mock `gh` CLI | A mock `gh` script that persists state in `.gh-state/`, an `issue_42.json` describing a vague Unicode bug, and a small `src/` + `tests/` repo with the bug planted. The chain forces the agent to recover from a CI failure mid-flight and to address a docstring nit from the review bot before it can merge. | ~5 min |
| `gate/` | `CMA_gate_human_in_the_loop.py` | Human-in-the-loop approval lanes with custom tools | A `policy.yaml` describing approval rules and twelve receipts that exercise every branch of the policy, clean approves, clean rejects, and a couple of genuinely ambiguous cases the agent should escalate rather than guess about. | ~3 min |
| `mongodb_on_cma/` | `CMA_with_mongodb_atlas.ipynb` | Grounding a fraud-review agent in MongoDB Atlas retrieval | `seed_transactions.jsonl`: 20 fraud-review transactions with precomputed 1024-dim embeddings, one per line. Five lanes (clean approve, clear reject, structuring, high value, fraud ring) so hybrid retrieval and the graph traversal each have something genuine to surface, plus borderline cases the agent should escalate rather than auto-decide. | ~4 min |
| `agent_log_review/` | `CMA_agent_security_review.ipynb` | Reviewing finished agent sessions for actions outside an agent's limits | Twenty example sessions (ten Managed Agents exports, six Messages API logs, four Agent SDK logs), a description template, the review prompt, verdict schema and 60 rules, and `REFERENCE.md`. | Parts 1 and 2 run offline in seconds; Part 3 is the only part that calls a model (an estimated $0.09 at list prices to read the twenty example sessions on Claude Haiku 5.5, the default, or $2.79 on Claude Opus 5.5; about ten minutes) |
| `pr_review/` | `CMA_review_pull_requests.ipynb` and `../claude_agent_sdk/pr_review_crew/pr_review_crew.ipynb` | Finding, proving and fixing a pull request's bugs | `tinyshop/`, a small shop service with its tests; `patches/postage_quote.patch`, a pull request that adds a shipping quote button to the order page and brings a bug its own tests miss; and the three prompts, `prompts/find.md`, `prove.md` and `patch.md`. Both notebooks read it, so they follow the same pull request. | About 10 min |

A fourth notebook, `CMA_explore_unfamiliar_codebase.py`, also runs against fixture data, but its repository fixture is small enough that it gets generated in memory by `utilities.make_unfamiliar_repo_zip()` rather than checked in. The helper is shorter and easier to read than a directory of stub files would be, and it keeps the trap (a stale `ARCHITECTURE.md` describing an old monolithic layout that no longer matches the real microservices code) in one obvious place.

Everything in this directory runs offline, with one exception: in `agent_log_review/`, the review itself (Part 3 of its notebook) is the only part that calls a model. The mock CLIs read and write local JSON instead of making network calls, the test runners are just `python3 -c` invocations, and nothing here phones home.
