Dream over the transcript files listed below: distill what they show into the memory directory at {mem_dir}.

<inputs>
{input_paths}
</inputs>

You have two predefined agents. "{analyzer_name}" reads one transcript and adds what it learned to memory. "{organizer_name}" tidies the whole memory once the analyzers are done. Run this as one workflow run and tell me what happened.

Work through the transcripts in groups of about 20, finishing each group before you start the next.
